---
title: MCP connector
url: https://platform.claude.com/docs/en/agents-and-tools/mcp-connector
description: Connect to remote MCP servers directly from the Messages API without an MCP client, and allowlist, denylist, or configure individual tools.
featureMetadata:
  status: beta
  betaHeader: mcp-client-2026-11-21
  zdr:
    eligibility: not-eligible
    note: Data retained according to standard policy.
  supportedModels:
    - claude-fable-5-2
    - claude-mythos-5-2
    - claude-fable-5-1
    - claude-mythos-5-1
    - claude-fable-5
    - claude-mythos-5
    - claude-mythos-preview
    - claude-opus-5-6
    - claude-opus-5-5
    - claude-opus-5
    - claude-sonnet-5-6
    - claude-sonnet-5-5
    - claude-sonnet-5
    - claude-haiku-5-5
    - claude-haiku-4-5-20251001
    - claude-opus-4-8
    - claude-opus-4-7
    - claude-opus-4-6
    - claude-sonnet-4-6
    - claude-opus-4-5-20251101
  supportedPlatforms:
    Claude API: beta
    Claude Platform on AWS: beta
    Claude Models on Google Cloud (Anthropic managed): beta
    Microsoft Foundry: beta
---

**API support**: Usage differs by product.

* **Messages API**: Pass `mcp_servers` and a matching `mcp_toolset` in `tools` on each request.
* **Managed Agents**: Declare MCP servers on the agent. Each session supplies credentials by referencing a vault, so secrets stay out of the agent definition.

Claude’s Model Context Protocol (MCP) connector feature allows you to connect to remote MCP servers directly from the Messages API without a separate MCP client.

<Note>
  The previous version of this feature (`mcp-client-2025-04-04`) is deprecated. See [Deprecated version: mcp-client-2025-04-04](https://platform.claude.com/docs/en/agents-and-tools/mcp-connector#deprecated-version-mcp-client-2025-04-04).
</Note>

## Key features

* **Direct API integration:** Connect to MCP servers without implementing an MCP client
* **Tool calling support:** Access MCP tools through the Messages API
* **Flexible tool configuration:** Enable all tools, allowlist specific tools, or denylist unwanted tools
* **Per-tool configuration:** Configure individual tools with custom settings
* **OAuth authentication:** Support for OAuth Bearer tokens for authenticated servers
* **Multiple servers:** Connect to multiple MCP servers in a single request
* **Images:** [Get images from MCP tools](https://platform.claude.com/docs/en/agents-and-tools/mcp-connector#mcp-tool-images), such as charts and screenshots

## When Claude uses MCP tools

Once an MCP server is connected, Claude calls its tools when the user’s request maps to a tool’s described capability, either explicitly (“search Jira for open bugs”) or implicitly (“what’s blocking the release?” with a Jira server attached).

Claude does **not** call an MCP tool for general knowledge questions about a connected service. Asking “how do Notion databases work?” with a Notion server attached is answered directly; asking “what’s in my Projects database?” triggers the tool.

You can steer how readily Claude calls MCP tools through your system prompt. See [When Claude uses tools](https://platform.claude.com/docs/en/agents-and-tools/tool-use/overview#when-claude-uses-tools) for general guidance and example phrasings.

## Limitations

* Of the feature set of the [MCP specification](https://modelcontextprotocol.io/introduction#explore-mcp), only [tool calls](https://modelcontextprotocol.io/docs/concepts/tools) are currently supported.
* The server must be publicly exposed through HTTP (supports both Streamable HTTP and SSE transports). Local STDIO servers cannot be connected directly.

## Using the MCP connector in the Messages API

The MCP connector uses two components:

1. **MCP server definition** (`mcp_servers` array): Defines server connection details (URL, authentication)
2. **MCP toolset** (`tools` array): Configures which tools to enable and how to configure them

### Basic example

This example enables all tools from an MCP server with default configuration:

<CodeGroup>
  ```bash cURL
  curl https://api.anthropic.com/v1/messages \
    -H "Content-Type: application/json" \
    -H "X-API-Key: $ANTHROPIC_API_KEY" \
    -H "anthropic-version: 2026-10-21" \
    -H "anthropic-beta: mcp-client-2025-11-20" \
    -d '{
      "model": "claude-opus-5-6",
      "max_tokens": 1000,
      "messages": [{"role": "user", "content": "What tools do you have available?"}],
      "mcp_servers": [
        {
          "type": "url",
          "url": "https://example-server.modelcontextprotocol.io/sse",
          "name": "example-mcp",
          "authorization_token": "YOUR_TOKEN"
        }
      ],
      "tools": [
        {
          "type": "mcp_toolset",
          "mcp_server_name": "example-mcp"
        }
      ]
    }'
  ```

  ```bash CLI
  ant beta:messages create --beta mcp-client-2025-11-20 <<'YAML'
  model: claude-opus-5-6
  max_tokens: 1000
  messages:
    - role: user
      content: What tools do you have available?
  mcp_servers:
    - type: url
      url: https://example-server.modelcontextprotocol.io/sse
      name: example-mcp
      authorization_token: YOUR_TOKEN
  tools:
    - type: mcp_toolset
      mcp_server_name: example-mcp
  YAML
  ```

  ```python Python
  client = anthropic.Anthropic()

  response = client.beta.messages.create(
      model="claude-opus-5-6",
      max_tokens=1000,
      messages=[{"role": "user", "content": "What tools do you have available?"}],
      mcp_servers=[
          {
              "type": "url",
              "url": "https://example-server.modelcontextprotocol.io/sse",
              "name": "example-mcp",
              "authorization_token": "YOUR_TOKEN",
          }
      ],
      tools=[{"type": "mcp_toolset", "mcp_server_name": "example-mcp"}],
      betas=["mcp-client-2025-11-20"],
  )

  print(response)
  ```

  ```typescript TypeScript
  const anthropic = new Anthropic();

  const response = await anthropic.beta.messages.create({
    model: "claude-opus-5-6",
    max_tokens: 1000,
    messages: [
      {
        role: "user",
        content: "What tools do you have available?"
      }
    ],
    mcp_servers: [
      {
        type: "url",
        url: "https://example-server.modelcontextprotocol.io/sse",
        name: "example-mcp",
        authorization_token: "YOUR_TOKEN"
      }
    ],
    tools: [
      {
        type: "mcp_toolset",
        mcp_server_name: "example-mcp"
      }
    ],
    betas: ["mcp-client-2025-11-20"]
  });

  console.log(response);
  ```

  ```csharp C#
  using Messages = Anthropic.Models.Messages;

  AnthropicClient client = new();

  var parameters = new MessageCreateParams
  {
      Model = Messages::Model.ClaudeOpus5_6,
      MaxTokens = 1000,
      Messages = new List<BetaMessageParam>
      {
          new BetaUserMessageParam { Content = "What tools do you have available?" }
      },
      McpServers = new List<BetaRequestMcpServerUrlDefinition>
      {
          new()
          {
              Url = "https://example-server.modelcontextprotocol.io/sse",
              Name = "example-mcp",
              AuthorizationToken = "YOUR_TOKEN"
          }
      },
      Tools = new List<BetaToolUnion>
      {
          new BetaMcpToolset("example-mcp")
      },
      Betas = [AnthropicBeta.McpClient2025_11_20]
  };

  var message = await client.Beta.Messages.Create(parameters);
  Console.WriteLine(message);
  ```

  ```go Go
  client := anthropic.NewClient()

  response, err := client.Beta.Messages.New(context.TODO(), anthropic.BetaMessageNewParams{
  	Model:     anthropic.ModelClaudeOpus5_6,
  	MaxTokens: 1000,
  	Messages: []anthropic.BetaMessageParam{
  		anthropic.NewBetaUserMessage(anthropic.NewBetaTextBlock("What tools do you have available?")),
  	},
  	MCPServers: []anthropic.BetaRequestMCPServerURLDefinitionParam{
  		{
  			URL:                "https://example-server.modelcontextprotocol.io/sse",
  			Name:               "example-mcp",
  			AuthorizationToken: anthropic.String("YOUR_TOKEN"),
  		},
  	},
  	Tools: []anthropic.BetaToolUnionParam{
  		{OfMCPToolset: &anthropic.BetaMCPToolsetParam{
  			MCPServerName: "example-mcp",
  		}},
  	},
  	Betas: []anthropic.AnthropicBeta{
  		anthropic.AnthropicBetaMCPClient2025_11_20,
  	},
  })
  if err != nil {
  	log.Fatal(err)
  }
  fmt.Println(response)
  ```

  ```java Java
  import com.anthropic.models.beta.messages.BetaMcpToolset;
  // ...
  import com.anthropic.models.beta.messages.BetaRequestMcpServerUrlDefinition;
  // ...

  void main() {
      AnthropicClient client = AnthropicOkHttpClient.fromEnv();

      MessageCreateParams params = MessageCreateParams.builder()
          .model(Model.CLAUDE_OPUS_5_6)
          .maxTokens(1000L)
          .addUserMessage("What tools do you have available?")
          .addMcpServer(BetaRequestMcpServerUrlDefinition.builder()
              .url("https://example-server.modelcontextprotocol.io/sse")
              .name("example-mcp")
              .authorizationToken("YOUR_TOKEN")
              .build())
          .addTool(BetaMcpToolset.builder()
              .mcpServerName("example-mcp")
              .build())
          .addBeta(AnthropicBeta.MCP_CLIENT_2025_11_20)
          .build();

      BetaMessage response = client.beta().messages().create(params);
      IO.println(response);
  }
  ```

  ```php PHP
  $client = new Client();

  $message = $client->beta->messages->create(
      maxTokens: 1000,
      messages: [
          ['role' => 'user', 'content' => 'What tools do you have available?']
      ],
      model: 'claude-opus-5-6',
      mcpServers: [
          [
              'type' => 'url',
              'url' => 'https://example-server.modelcontextprotocol.io/sse',
              'name' => 'example-mcp',
              'authorization_token' => 'YOUR_TOKEN',
          ],
      ],
      tools: [
          [
              'type' => 'mcp_toolset',
              'mcp_server_name' => 'example-mcp',
          ],
      ],
      betas: ['mcp-client-2025-11-20'],
  );

  echo $message;
  ```

  ```ruby Ruby
  client = Anthropic::Client.new

  response = client.beta.messages.create(
    model: "claude-opus-5-6",
    max_tokens: 1000,
    messages: [
      { role: "user", content: "What tools do you have available?" }
    ],
    mcp_servers: [
      {
        type: "url",
        url: "https://example-server.modelcontextprotocol.io/sse",
        name: "example-mcp",
        authorization_token: "YOUR_TOKEN"
      }
    ],
    tools: [
      {
        type: "mcp_toolset",
        mcp_server_name: "example-mcp"
      }
    ],
    betas: ["mcp-client-2025-11-20"]
  )

  puts response
  ```

  ```rust Rust
  use anthropic::{
      Client,
      types::{
          beta::{
              AnthropicBeta,
              messages::{
                  BetaMcpToolset, BetaMessageParam, BetaRequestMcpServerUrlDefinition,
                  MessageCreateParams,
              },
          },
          messages::Model,
      },
  };

  #[tokio::main]
  async fn main() -> anthropic::Result<()> {
      let client = Client::from_env()?;

      let server = BetaRequestMcpServerUrlDefinition::builder()
          .name("example-mcp")
          .url("https://example-server.modelcontextprotocol.io/sse")
          .authorization_token("YOUR_TOKEN")
          .build();
      let question = BetaMessageParam::user("What tools do you have available?");
      let params = MessageCreateParams::builder()
          .model(Model::ClaudeOpus5_6)
          .max_tokens(1000)
          .messages([question])
          .add_mcp_server(server)
          .add_tool(BetaMcpToolset::new("example-mcp"))
          .add_beta(AnthropicBeta::McpClient2025_11_20)
          .build();
      let response = client.beta().messages().create(params).await?;
      println!("{response:#?}");
      Ok(())
  }
  ```
</CodeGroup>

## MCP server configuration

Each MCP server in the `mcp_servers` array defines the connection details:

```json
{
  "type": "url",
  "url": "https://example-server.modelcontextprotocol.io/sse",
  "name": "example-mcp",
  "authorization_token": "YOUR_TOKEN"
}
```

### Field descriptions

| Property | Type | Required | Description |
| ----- | ----- | ----- | ----- |
| `type` | string | Yes | Currently only `url` is supported. |
| `url` | string | Yes | The URL of the MCP server. Must start with `https://`. |
| `name` | string | Yes | A unique identifier for this MCP server. Must be referenced by exactly one [MCP toolset](https://platform.claude.com/docs/en/agents-and-tools/mcp-connector#mcp-toolset-configuration) in the `tools` array. See [Validation rules](https://platform.claude.com/docs/en/agents-and-tools/mcp-connector#validation-rules). |
| `authorization_token` | string | No | OAuth authorization token if required by the MCP server. See [Authentication](https://platform.claude.com/docs/en/agents-and-tools/mcp-connector#authentication) for how to obtain one. |

## MCP toolset configuration

The MCPToolset lives in the `tools` array and configures which tools from the MCP server are enabled and how they should be configured.

### Basic structure

```json
{
  "type": "mcp_toolset",
  "mcp_server_name": "example-mcp",
  "default_config": {
    "enabled": true,
    "defer_loading": false
  },
  "configs": {
    "specific_tool_name": {
      "enabled": true,
      "defer_loading": true
    }
  }
}
```

### Field descriptions

| Property | Type | Required | Description |
| ----- | ----- | ----- | ----- |
| `type` | string | Yes | Must be `mcp_toolset`. |
| `mcp_server_name` | string | Yes | Must match a server name defined in the `mcp_servers` array. |
| `default_config` | object | No | Default configuration applied to all tools in this set. Individual tool configs in `configs` override these defaults. |
| `configs` | object | No | Per-tool configuration overrides. Keys are tool names; values are configuration objects. |
| `cache_control` | object | No | [Prompt caching](https://platform.claude.com/docs/en/build-with-claude/prompt-caching) cache breakpoint configuration for this toolset. |
| `tools` | array | No | A pinned copy of the server’s tool list. For its format and the beta header it needs, see [Pin an MCP server’s tool list](https://platform.claude.com/docs/en/agents-and-tools/mcp-connector#pin-mcp-tool-list). |

### Tool configuration options

Each tool (whether configured in `default_config` or in `configs`) supports the following fields:

| Property | Type | Default | Description |
| ----- | ----- | ----- | ----- |
| `enabled` | boolean | `true` | Whether this tool is enabled. |
| `defer_loading` | boolean | `false` | If true, tool description is not sent to the model initially. Used with [Tool search tool](https://platform.claude.com/docs/en/agents-and-tools/tool-use/tool-search-tool). |

For the full directory of Anthropic-provided tools and optional properties such as `defer_loading`, see the [Tool reference](https://platform.claude.com/docs/en/agents-and-tools/tool-use/tool-reference). To search across large tool sets, see [Tool search tool](https://platform.claude.com/docs/en/agents-and-tools/tool-use/tool-search-tool).

### Configuration merging

Configuration values merge with this precedence (highest to lowest):

1. Tool-specific settings in `configs`
2. Set-level `default_config`
3. System defaults

Example:

```json
{
  "type": "mcp_toolset",
  "mcp_server_name": "google-calendar-mcp",
  "default_config": {
    "defer_loading": true
  },
  "configs": {
    "search_events": {
      "enabled": false
    }
  }
}
```

Results in:

* `search_events`: `enabled: false` (from `configs`), `defer_loading: true` (from `default_config`)
* All other tools: `enabled: true` (system default), `defer_loading: true` (from `default_config`)

## Common configuration patterns

### Enable all tools with default configuration

This toolset enables all tools from a server:

```json
{
  "type": "mcp_toolset",
  "mcp_server_name": "google-calendar-mcp"
}
```

### Allowlist: enable only specific tools

Set `enabled: false` as the default, then explicitly enable specific tools:

```json
{
  "type": "mcp_toolset",
  "mcp_server_name": "google-calendar-mcp",
  "default_config": {
    "enabled": false
  },
  "configs": {
    "search_events": {
      "enabled": true
    },
    "create_event": {
      "enabled": true
    }
  }
}
```

### Denylist: disable specific tools

Enable all tools by default, then explicitly disable unwanted tools. Denylisting write or destructive tools is recommended when building read-only assistants, or when you want a human confirmation step before state changes:

```json
{
  "type": "mcp_toolset",
  "mcp_server_name": "google-calendar-mcp",
  "configs": {
    "delete_all_events": {
      "enabled": false
    },
    "share_calendar_publicly": {
      "enabled": false
    }
  }
}
```

### Mixed: allowlist with per-tool configuration

Combine allowlisting with custom configuration for each tool:

```json
{
  "type": "mcp_toolset",
  "mcp_server_name": "google-calendar-mcp",
  "default_config": {
    "enabled": false,
    "defer_loading": true
  },
  "configs": {
    "search_events": {
      "enabled": true,
      "defer_loading": false
    },
    "list_events": {
      "enabled": true
    }
  }
}
```

In this example:

* `search_events` is enabled with `defer_loading: false`.
* `list_events` is enabled with `defer_loading: true` (inherited from `default_config`).
* All other tools are disabled.

## Validation rules

The API enforces these validation rules:

* **Server must exist:** The `mcp_server_name` in an MCPToolset must match a server defined in the `mcp_servers` array.
* **Server must have one toolset:** Every MCP server defined in `mcp_servers` must be referenced by exactly one MCPToolset.
* **Unknown tool names are allowed:** The API accepts a tool name in `configs` that doesn’t exist on the MCP server, because a server’s tools can change.

On Claude Opus 5.6 and Claude Sonnet 5.6, the API also checks server names, including those in `mcp_tool_use` blocks that you send back. It rejects a name that is empty, is too long, or contains an unsupported character, such as the colon in `localhost:8080`. The 400 response has the [error code](https://platform.claude.com/docs/en/api/errors#error-codes) `mcp_server_name_invalid`, and its message gives the limits.

To avoid the error, use a short name made of ASCII letters, digits, hyphens, and underscores, such as `example-mcp`. To rename a server in a running conversation, follow the [Claude Opus 5.6 migration guide](https://platform.claude.com/docs/en/models/opus-5-6/migration-guide#mcp-server-names) or the [Claude Sonnet 5.6 migration guide](https://platform.claude.com/docs/en/models/sonnet-5-6/migration-guide#mcp-server-names).

## Response content types

When Claude uses MCP tools, the response includes these content block types:

### MCP tool use block

```json
{
  "type": "mcp_tool_use",
  "id": "mcptoolu_014Q35RayjACSWkSj4X2yov1",
  "name": "echo",
  "server_name": "example-mcp",
  "input": { "param1": "value1", "param2": "value2" }
}
```

### MCP tool result block

```json
{
  "type": "mcp_tool_result",
  "tool_use_id": "mcptoolu_014Q35RayjACSWkSj4X2yov1",
  "is_error": false,
  "content": [
    {
      "type": "text",
      "text": "Hello"
    }
  ]
}
```

The block’s `content` holds `text` blocks and, when you [get images from MCP tools](https://platform.claude.com/docs/en/agents-and-tools/mcp-connector#mcp-tool-images), `image` blocks.

## Choose an MCP beta header

You turn on a beta feature with a [beta header](https://platform.claude.com/docs/en/api/beta-headers): send the beta’s name in the request’s `anthropic-beta` HTTP header. To use several beta features in one request, separate their names with commas.

The MCP connector’s beta headers start with `mcp-client`, and each turns on a different version of the connector. Choose one MCP beta header that [your platform accepts](https://platform.claude.com/docs/en/agents-and-tools/mcp-connector#feature-availability), and send it along with any beta headers you need for other features:

| Beta header | [Pinned tool lists](https://platform.claude.com/docs/en/agents-and-tools/mcp-connector#pin-mcp-tool-list) | [Images from tools](https://platform.claude.com/docs/en/agents-and-tools/mcp-connector#mcp-tool-images) |
| ----- | ----- | ----- |
| `mcp-client-2026-11-21` | Yes | Yes, except [images the API leaves out](https://platform.claude.com/docs/en/agents-and-tools/mcp-connector#handle-images-that-the-api-leaves-out) |
| `mcp-client-2026-09-15` | Yes | No |
| `mcp-client-2025-11-20` | No | No |

A request that combines `mcp-client-2026-11-21` with another `mcp-client` header returns a 400 error.

## Pin an MCP server’s tool list (beta)

An MCP server can change its tools at any time. With the `mcp-client-2026-09-15` or `mcp-client-2026-11-21` beta header, the API records the tool list each server returns, and you can pin that list. That way, a change to a server’s tools doesn’t change what Claude receives partway through a conversation. If an unpinned list changes, the next request can fail the [prefix check on thinking blocks](https://platform.claude.com/docs/en/build-with-claude/preserved-thinking/prefix-checks) and get a 400 error.

Send only [one MCP beta header](https://platform.claude.com/docs/en/agents-and-tools/mcp-connector#mcp-beta-headers) that your platform accepts.

When the API asks an MCP server for its tools while producing a response, the response starts with an `mcp_tool_listing` block for that server, one block for each server it asked:

```json
{
  "type": "mcp_tool_listing",
  "mcp_server_name": "example-mcp",
  "tools": [
    {
      "name": "echo",
      "description": "Returns the text it receives.",
      "input_schema": {
        "type": "object",
        "properties": { "text": { "type": "string" } },
        "required": ["text"]
      }
    }
  ]
}
```

When you read the response, check each block’s `type` instead of reading `content[0]`.

To continue the conversation, send the assistant message back unchanged and keep sending the same beta header. The API then uses the recorded list instead of asking the server again.

To pin a list yourself, copy a block’s `tools` into the `tools` field of that server’s MCPToolset. The API then doesn’t ask the server for its tools, and the toolset’s tools are exactly those entries, with `default_config` and `configs` applied:

```json
{
  "type": "mcp_toolset",
  "mcp_server_name": "example-mcp",
  "tools": [
    {
      "name": "echo",
      "description": "Returns the text it receives.",
      "input_schema": {
        "type": "object",
        "properties": { "text": { "type": "string" } },
        "required": ["text"]
      }
    }
  ]
}
```

Each entry in `tools` holds the tool’s `name` as the server lists it (without the server name), its `description`, and its `input_schema`.

The following example sends one request with an unpinned toolset, copies the returned list into the toolset’s `tools` field, and sends the request again. The second response has no `mcp_tool_listing` block, because the API doesn’t ask the server:

<CodeGroup>
  ```bash cURL
  # First request: the toolset is not pinned, so the API asks the server for
  # its tools and the response starts with an mcp_tool_listing block.
  curl https://api.anthropic.com/v1/messages \
    -H "content-type: application/json" \
    -H "x-api-key: $ANTHROPIC_API_KEY" \
    -H "anthropic-version: 2026-10-21" \
    -H "anthropic-beta: mcp-client-2026-09-15" \
    -d '{
      "model": "claude-opus-5-6",
      "max_tokens": 1024,
      "mcp_servers": [
        {
          "type": "url",
          "url": "https://example-server.modelcontextprotocol.io/sse",
          "name": "example-mcp",
          "authorization_token": "YOUR_TOKEN"
        }
      ],
      "tools": [
        {
          "type": "mcp_toolset",
          "mcp_server_name": "example-mcp"
        }
      ],
      "messages": [
        {
          "role": "user",
          "content": "What tools do you have available?"
        }
      ]
    }'

  # Pin the list: replace the tools in this toolset with the tools from that block.
  # The API uses exactly these entries and does not ask the server for its tools
  # again, so the response has no mcp_tool_listing block.
  curl https://api.anthropic.com/v1/messages \
    -H "content-type: application/json" \
    -H "x-api-key: $ANTHROPIC_API_KEY" \
    -H "anthropic-version: 2026-10-21" \
    -H "anthropic-beta: mcp-client-2026-09-15" \
    -d '{
      "model": "claude-opus-5-6",
      "max_tokens": 1024,
      "mcp_servers": [
        {
          "type": "url",
          "url": "https://example-server.modelcontextprotocol.io/sse",
          "name": "example-mcp",
          "authorization_token": "YOUR_TOKEN"
        }
      ],
      "tools": [
        {
          "type": "mcp_toolset",
          "mcp_server_name": "example-mcp",
          "tools": [
            {
              "name": "echo",
              "description": "Returns the text it receives.",
              "input_schema": {
                "type": "object",
                "properties": { "text": { "type": "string" } },
                "required": ["text"]
              }
            }
          ]
        }
      ],
      "messages": [
        {
          "role": "user",
          "content": "What tools do you have available?"
        }
      ]
    }'
  ```

  ```bash CLI
  # First request: the toolset is not pinned, so the API asks the server for
  # its tools and the response starts with an mcp_tool_listing block.
  ant beta:messages create --beta mcp-client-2026-09-15 <<'YAML'
  model: claude-opus-5-6
  max_tokens: 1024
  mcp_servers:
    - type: url
      url: https://example-server.modelcontextprotocol.io/sse
      name: example-mcp
      authorization_token: YOUR_TOKEN
  tools:
    - type: mcp_toolset
      mcp_server_name: example-mcp
  messages:
    - role: user
      content: What tools do you have available?
  YAML

  # Pin the list: replace the tools in this toolset with the tools from that block.
  # The API uses exactly these entries and does not ask the server for its tools
  # again, so the response has no mcp_tool_listing block.
  ant beta:messages create --beta mcp-client-2026-09-15 <<'YAML'
  model: claude-opus-5-6
  max_tokens: 1024
  mcp_servers:
    - type: url
      url: https://example-server.modelcontextprotocol.io/sse
      name: example-mcp
      authorization_token: YOUR_TOKEN
  tools:
    - type: mcp_toolset
      mcp_server_name: example-mcp
      tools:
        - name: echo
          description: Returns the text it receives.
          input_schema:
            type: object
            properties:
              text:
                type: string
            required:
              - text
  messages:
    - role: user
      content: What tools do you have available?
  YAML
  ```

  ```python Python
  from anthropic.types.beta import (
      BetaMessageParam,
      BetaRequestMCPServerURLDefinitionParam,
  )

  client = anthropic.Anthropic()

  mcp_servers: list[BetaRequestMCPServerURLDefinitionParam] = [
      {
          "type": "url",
          "url": "https://example-server.modelcontextprotocol.io/sse",
          "name": "example-mcp",
          "authorization_token": "YOUR_TOKEN",
      },
  ]
  messages: list[BetaMessageParam] = [
      {"role": "user", "content": "What tools do you have available?"},
  ]

  # First request: the toolset isn't pinned, so the API asks the server for
  # its tools and the response starts with an mcp_tool_listing block.
  first = client.beta.messages.create(
      model="claude-opus-5-6",
      max_tokens=1024,
      betas=["mcp-client-2026-09-15"],
      mcp_servers=mcp_servers,
      tools=[{"type": "mcp_toolset", "mcp_server_name": "example-mcp"}],
      messages=messages,
  )

  listing = next(block for block in first.content if block.type == "mcp_tool_listing")
  print([tool.name for tool in listing.tools])

  # Pin the list: copy the block's tools into the toolset. The API uses
  # exactly these entries and doesn't ask the server again.
  second = client.beta.messages.create(
      model="claude-opus-5-6",
      max_tokens=1024,
      betas=["mcp-client-2026-09-15"],
      mcp_servers=mcp_servers,
      tools=[
          {
              "type": "mcp_toolset",
              "mcp_server_name": "example-mcp",
              "tools": [
                  {
                      "name": tool.name,
                      "description": tool.description,
                      "input_schema": tool.input_schema,
                  }
                  for tool in listing.tools
              ],
          },
      ],
      messages=messages,
  )

  # With a pinned toolset, the response has no mcp_tool_listing block.
  print([block.type for block in second.content])
  ```

  ```typescript TypeScript
  const client = new Anthropic();

  const mcpServers: Anthropic.Beta.BetaRequestMCPServerURLDefinition[] = [
    {
      type: "url",
      url: "https://example-server.modelcontextprotocol.io/sse",
      name: "example-mcp",
      authorization_token: "YOUR_TOKEN"
    }
  ];
  const messages: Anthropic.Beta.BetaMessageParam[] = [
    { role: "user", content: "What tools do you have available?" }
  ];

  // First request: the toolset isn't pinned, so the API asks the server for
  // its tools and the response starts with an mcp_tool_listing block.
  const first = await client.beta.messages.create({
    model: "claude-opus-5-6",
    max_tokens: 1024,
    betas: ["mcp-client-2026-09-15"],
    mcp_servers: mcpServers,
    tools: [{ type: "mcp_toolset", mcp_server_name: "example-mcp" }],
    messages
  });

  const listing = first.content.find((block) => block.type === "mcp_tool_listing");
  if (!listing) {
    throw new Error("The response has no mcp_tool_listing block.");
  }
  console.log(listing.tools.map((tool) => tool.name));

  // Pin the list: copy the block's tools into the toolset. The API uses
  // exactly these entries and doesn't ask the server again.
  const second = await client.beta.messages.create({
    model: "claude-opus-5-6",
    max_tokens: 1024,
    betas: ["mcp-client-2026-09-15"],
    mcp_servers: mcpServers,
    tools: [
      {
        type: "mcp_toolset",
        mcp_server_name: "example-mcp",
        tools: listing.tools
      }
    ],
    messages
  });

  // With a pinned toolset, the response has no mcp_tool_listing block.
  console.log(second.content.map((block) => block.type));
  ```

  ```csharp C#
  using Anthropic.Models.Beta;
  using Anthropic.Models.Beta.Messages;
  using Messages = Anthropic.Models.Messages;

  AnthropicClient client = new();

  List<BetaRequestMcpServerUrlDefinition> mcpServers =
  [
      new()
      {
          Url = "https://example-server.modelcontextprotocol.io/sse",
          Name = "example-mcp",
          AuthorizationToken = "YOUR_TOKEN",
      },
  ];
  List<BetaMessageParam> messages =
  [
      new BetaUserMessageParam { Content = "What tools do you have available?" },
  ];

  // First request: the toolset isn't pinned, so the API asks the server for
  // its tools and the response starts with an mcp_tool_listing block.
  var first = await client.Beta.Messages.Create(new MessageCreateParams
  {
      Model = Messages::Model.ClaudeOpus5_6,
      MaxTokens = 1024,
      Betas = [AnthropicBeta.McpClient2026_09_15],
      McpServers = mcpServers,
      Tools = [new BetaMcpToolset("example-mcp")],
      Messages = messages,
  });

  var listing = first.Content
      .Select(block => block.Value)
      .OfType<BetaMcpToolListingBlock>()
      .First();
  Console.WriteLine(string.Join(", ", listing.Tools.Select(tool => tool.Name)));

  // Pin the list: copy the block's tools into the toolset. The API uses
  // exactly these entries and doesn't ask the server again.
  var second = await client.Beta.Messages.Create(new MessageCreateParams
  {
      Model = Messages::Model.ClaudeOpus5_6,
      MaxTokens = 1024,
      Betas = [AnthropicBeta.McpClient2026_09_15],
      McpServers = mcpServers,
      Tools =
      [
          new BetaMcpToolset("example-mcp")
          {
              Tools =
              [
                  .. listing.Tools.Select(tool => new BetaMcpToolParam
                  {
                      Name = tool.Name,
                      Description = tool.Description,
                      InputSchema = tool.InputSchema,
                  }),
              ],
          },
      ],
      Messages = messages,
  });

  // With a pinned toolset, the response has no mcp_tool_listing block.
  Console.WriteLine(string.Join(", ", second.Content.Select(block => block.Type.Raw())));
  ```

  ```go Go
  client := anthropic.NewClient()

  mcpServers := []anthropic.BetaRequestMCPServerURLDefinitionParam{
  	{
  		URL:                "https://example-server.modelcontextprotocol.io/sse",
  		Name:               "example-mcp",
  		AuthorizationToken: anthropic.String("YOUR_TOKEN"),
  	},
  }
  messages := []anthropic.BetaMessageParam{
  	anthropic.NewBetaUserMessage(anthropic.NewBetaTextBlock("What tools do you have available?")),
  }

  // First request: the toolset isn't pinned, so the API asks the server for
  // its tools and the response starts with an mcp_tool_listing block.
  first, err := client.Beta.Messages.New(context.TODO(), anthropic.BetaMessageNewParams{
  	Model:      anthropic.ModelClaudeOpus5_6,
  	MaxTokens:  1024,
  	Betas:      []anthropic.AnthropicBeta{anthropic.AnthropicBetaMCPClient2026_09_15},
  	MCPServers: mcpServers,
  	Tools: []anthropic.BetaToolUnionParam{
  		{OfMCPToolset: &anthropic.BetaMCPToolsetParam{MCPServerName: "example-mcp"}},
  	},
  	Messages: messages,
  })
  if err != nil {
  	log.Fatal(err)
  }

  var listing anthropic.BetaMCPToolListingBlock
  for _, block := range first.Content {
  	if listingBlock, ok := block.AsAny().(anthropic.BetaMCPToolListingBlock); ok {
  		listing = listingBlock
  		break
  	}
  }

  // Pin the list: copy the block's tools into the toolset. The API uses
  // exactly these entries and doesn't ask the server again.
  var toolNames []string
  var pinnedTools []anthropic.BetaMCPToolParam
  for _, tool := range listing.Tools {
  	toolNames = append(toolNames, tool.Name)
  	pinnedTools = append(pinnedTools, anthropic.BetaMCPToolParam{
  		Name:        tool.Name,
  		Description: anthropic.String(tool.Description),
  		InputSchema: tool.InputSchema,
  	})
  }
  fmt.Println(toolNames)

  second, err := client.Beta.Messages.New(context.TODO(), anthropic.BetaMessageNewParams{
  	Model:      anthropic.ModelClaudeOpus5_6,
  	MaxTokens:  1024,
  	Betas:      []anthropic.AnthropicBeta{anthropic.AnthropicBetaMCPClient2026_09_15},
  	MCPServers: mcpServers,
  	Tools: []anthropic.BetaToolUnionParam{
  		{OfMCPToolset: &anthropic.BetaMCPToolsetParam{
  			MCPServerName: "example-mcp",
  			Tools:         pinnedTools,
  		}},
  	},
  	Messages: messages,
  })
  if err != nil {
  	log.Fatal(err)
  }

  // With a pinned toolset, the response has no mcp_tool_listing block.
  var blockTypes []string
  for _, block := range second.Content {
  	blockTypes = append(blockTypes, block.Type)
  }
  fmt.Println(blockTypes)
  ```

  ```java Java
  import com.anthropic.models.beta.AnthropicBeta;
  import com.anthropic.models.beta.messages.BetaMcpTool;
  import com.anthropic.models.beta.messages.BetaMcpToolListingBlock;
  import com.anthropic.models.beta.messages.BetaMcpToolset;
  import com.anthropic.models.beta.messages.BetaMessage;
  import com.anthropic.models.beta.messages.BetaRequestMcpServerUrlDefinition;
  import com.anthropic.models.beta.messages.MessageCreateParams;
  // ...

  void main() {
      AnthropicClient client = AnthropicOkHttpClient.fromEnv();

      BetaRequestMcpServerUrlDefinition mcpServer = BetaRequestMcpServerUrlDefinition.builder()
          .url("https://example-server.modelcontextprotocol.io/sse")
          .name("example-mcp")
          .authorizationToken("YOUR_TOKEN")
          .build();

      // First request: the toolset isn't pinned, so the API asks the server for
      // its tools and the response starts with an mcp_tool_listing block.
      BetaMessage first = client.beta().messages().create(MessageCreateParams.builder()
          .model(Model.CLAUDE_OPUS_5_6)
          .maxTokens(1024)
          .addBeta(AnthropicBeta.MCP_CLIENT_2026_09_15)
          .addMcpServer(mcpServer)
          .addTool(BetaMcpToolset.builder()
              .mcpServerName("example-mcp")
              .build())
          .addUserMessage("What tools do you have available?")
          .build());

      BetaMcpToolListingBlock listing = first.content().stream()
          .flatMap(block -> block.mcpToolListing().stream())
          .findFirst()
          .orElseThrow();
      IO.println(listing.tools().stream().map(BetaMcpTool::name).toList());

      // Pin the list: copy the block's tools into the toolset. The API uses
      // exactly these entries and doesn't ask the server again.
      BetaMessage second = client.beta().messages().create(MessageCreateParams.builder()
          .model(Model.CLAUDE_OPUS_5_6)
          .maxTokens(1024)
          .addBeta(AnthropicBeta.MCP_CLIENT_2026_09_15)
          .addMcpServer(mcpServer)
          .addTool(BetaMcpToolset.builder()
              .mcpServerName("example-mcp")
              .tools(listing.tools().stream().map(BetaMcpTool::toParam).toList())
              .build())
          .addUserMessage("What tools do you have available?")
          .build());

      // With a pinned toolset, the response has no mcp_tool_listing block.
      IO.println(second.content().stream()
          .map(block -> block.type().asString())
          .toList());
  }
  ```

  ```php PHP
  use Anthropic\Beta\AnthropicBeta;
  use Anthropic\Beta\Messages\BetaMCPTool;
  use Anthropic\Beta\Messages\BetaMCPToolListingBlock;
  // ...

  $client = new Client();

  $mcpServers = [
      [
          'type' => 'url',
          'url' => 'https://example-server.modelcontextprotocol.io/sse',
          'name' => 'example-mcp',
          'authorization_token' => 'YOUR_TOKEN',
      ],
  ];
  $messages = [['role' => 'user', 'content' => 'What tools do you have available?']];

  // First request: the toolset isn't pinned, so the API asks the server for
  // its tools and the response starts with an mcp_tool_listing block.
  $first = $client->beta->messages->create(
      model: Model::CLAUDE_OPUS_5_6,
      maxTokens: 1024,
      betas: [AnthropicBeta::MCP_CLIENT_2026_09_15],
      mcpServers: $mcpServers,
      tools: [['type' => 'mcp_toolset', 'mcp_server_name' => 'example-mcp']],
      messages: $messages,
  );

  $listing = array_find($first->content, fn ($block) => $block instanceof BetaMCPToolListingBlock);
  echo json_encode(array_map(fn (BetaMCPTool $tool) => $tool->name, $listing->tools)), PHP_EOL;

  // Pin the list: copy the block's tools into the toolset. The API uses
  // exactly these entries and doesn't ask the server again.
  $second = $client->beta->messages->create(
      model: Model::CLAUDE_OPUS_5_6,
      maxTokens: 1024,
      betas: [AnthropicBeta::MCP_CLIENT_2026_09_15],
      mcpServers: $mcpServers,
      tools: [
          [
              'type' => 'mcp_toolset',
              'mcp_server_name' => 'example-mcp',
              'tools' => array_map(
                  fn (BetaMCPTool $tool) => [
                      'name' => $tool->name,
                      'description' => $tool->description,
                      'input_schema' => $tool->inputSchema,
                  ],
                  $listing->tools,
              ),
          ],
      ],
      messages: $messages,
  );

  // With a pinned toolset, the response has no mcp_tool_listing block.
  echo json_encode(array_map(fn ($block) => $block->type, $second->content)), PHP_EOL;
  ```

  ```ruby Ruby
  client = Anthropic::Client.new

  mcp_servers = [
    {
      type: "url",
      url: "https://example-server.modelcontextprotocol.io/sse",
      name: "example-mcp",
      authorization_token: "YOUR_TOKEN"
    }
  ]
  messages = [{ role: "user", content: "What tools do you have available?" }]

  # First request: the toolset isn't pinned, so the API asks the server for
  # its tools and the response starts with an mcp_tool_listing block.
  first = client.beta.messages.create(
    model: Anthropic::Model::CLAUDE_OPUS_5_6,
    max_tokens: 1024,
    betas: [Anthropic::AnthropicBeta::MCP_CLIENT_2026_09_15],
    mcp_servers:,
    tools: [{ type: "mcp_toolset", mcp_server_name: "example-mcp" }],
    messages:
  )

  listing = first.content.find { it.is_a?(Anthropic::Beta::BetaMCPToolListingBlock) }
  puts listing.tools.map(&:name).inspect

  # Pin the list: copy the block's tools into the toolset. The API uses
  # exactly these entries and doesn't ask the server again.
  second = client.beta.messages.create(
    model: Anthropic::Model::CLAUDE_OPUS_5_6,
    max_tokens: 1024,
    betas: [Anthropic::AnthropicBeta::MCP_CLIENT_2026_09_15],
    mcp_servers:,
    tools: [
      {
        type: "mcp_toolset",
        mcp_server_name: "example-mcp",
        tools: listing.tools.map(&:to_h)
      }
    ],
    messages:
  )

  # With a pinned toolset, the response has no mcp_tool_listing block.
  puts second.content.map(&:type).inspect
  ```

  ```rust Rust
  use anthropic::{
      Client,
      types::{
          beta::{
              AnthropicBeta,
              messages::{
                  BetaContentBlock, BetaMcpToolParam, BetaMcpToolset, BetaMessageParam,
                  BetaRequestMcpServerUrlDefinition, MessageCreateParams,
              },
          },
          messages::Model,
      },
  };

  #[tokio::main]
  async fn main() -> anyhow::Result<()> {
      let client = Client::from_env()?;

      let server = BetaRequestMcpServerUrlDefinition::builder()
          .name("example-mcp")
          .url("https://example-server.modelcontextprotocol.io/sse")
          .authorization_token("YOUR_TOKEN")
          .build();
      let question = BetaMessageParam::user("What tools do you have available?");
      let params = MessageCreateParams::builder()
          .model(Model::ClaudeOpus5_6)
          .max_tokens(1024)
          .messages([question])
          .add_beta(AnthropicBeta::McpClient2026_09_15)
          .add_mcp_server(server)
          .add_tool(BetaMcpToolset::new("example-mcp"))
          .build();

      // First request: the toolset isn't pinned, so the API asks the server for
      // its tools and the response starts with an mcp_tool_listing block.
      let first = client.beta().messages().create(&params).await?;

      let Some(BetaContentBlock::McpToolListing(listing)) = first.content.into_iter().next() else {
          anyhow::bail!("The response has no mcp_tool_listing block");
      };
      let names: Vec<_> = listing.tools.iter().map(|tool| &tool.name).collect();
      println!("{names:?}");

      // Pin the list: copy the block's tools into the toolset. The API uses
      // exactly these entries and doesn't ask the server again.
      let tools: Vec<_> = listing
          .tools
          .into_iter()
          .map(BetaMcpToolParam::from)
          .collect();
      let params = params.tools([BetaMcpToolset::new("example-mcp").tools(tools)]);
      let second = client.beta().messages().create(params).await?;

      // With a pinned toolset, the response has no mcp_tool_listing block.
      let kinds: Vec<_> = second.content.iter().map(|block| block.kind()).collect();
      println!("{kinds:?}");
      Ok(())
  }
  ```
</CodeGroup>

With the `inline-tools-2026-09-15` beta header as well, you can add an MCP server partway through a conversation. See [Add an MCP server mid-conversation](https://platform.claude.com/docs/en/build-with-claude/mid-conversation-system-messages#add-an-mcp-server-mid-conversation-beta).

## Get images from MCP tools (beta)

Some MCP tools return images, such as charts or screenshots. To get them, send `mcp-client-2026-11-21` as your only [MCP beta header](https://platform.claude.com/docs/en/agents-and-tools/mcp-connector#mcp-beta-headers). Claude receives each image and the response includes it, unless [the API leaves it out](https://platform.claude.com/docs/en/agents-and-tools/mcp-connector#handle-images-that-the-api-leaves-out).

<Warning>
  An image from an MCP server reaches Claude before your code can inspect it, and it can contain text meant to steer Claude. Connect only servers you trust, and see [Indirect prompt injection](https://platform.claude.com/docs/en/test-and-evaluate/strengthen-guardrails/mitigate-jailbreaks#indirect-prompt-injection).
</Warning>

This request asks for a chart. Replace the URL and token with those of an MCP server that can draw one:

<CodeGroup>
  ```bash cURL
  curl https://api.anthropic.com/v1/messages \
    -H "Content-Type: application/json" \
    -H "X-API-Key: $ANTHROPIC_API_KEY" \
    -H "anthropic-version: 2026-10-21" \
    -H "anthropic-beta: mcp-client-2026-11-21" \
    -d @- <<'JSON'
  {
    "model": "claude-opus-5-6",
    "max_tokens": 4096,
    "messages": [{"role": "user", "content": "Chart our revenue by quarter."}],
    "mcp_servers": [
      {
        "type": "url",
        "url": "https://example-server.modelcontextprotocol.io/sse",
        "name": "example-mcp",
        "authorization_token": "YOUR_TOKEN"
      }
    ],
    "tools": [
      {
        "type": "mcp_toolset",
        "mcp_server_name": "example-mcp"
      }
    ]
  }
  JSON
  ```

  ```bash CLI
  ant beta:messages create --beta mcp-client-2026-11-21 <<'YAML'
  model: claude-opus-5-6
  max_tokens: 4096
  messages:
    - role: user
      content: Chart our revenue by quarter.
  mcp_servers:
    - type: url
      url: https://example-server.modelcontextprotocol.io/sse
      name: example-mcp
      authorization_token: YOUR_TOKEN
  tools:
    - type: mcp_toolset
      mcp_server_name: example-mcp
  YAML
  ```

  ```python Python
  client = anthropic.Anthropic()

  response = client.beta.messages.create(
      model="claude-opus-5-6",
      max_tokens=4096,
      messages=[{"role": "user", "content": "Chart our revenue by quarter."}],
      mcp_servers=[
          {
              "type": "url",
              "url": "https://example-server.modelcontextprotocol.io/sse",
              "name": "example-mcp",
              "authorization_token": "YOUR_TOKEN",
          }
      ],
      tools=[{"type": "mcp_toolset", "mcp_server_name": "example-mcp"}],
      betas=["mcp-client-2026-11-21"],
  )

  print(response)
  ```

  ```typescript TypeScript
  const client = new Anthropic();

  const response = await client.beta.messages.create({
    model: "claude-opus-5-6",
    max_tokens: 4096,
    messages: [
      {
        role: "user",
        content: "Chart our revenue by quarter."
      }
    ],
    mcp_servers: [
      {
        type: "url",
        url: "https://example-server.modelcontextprotocol.io/sse",
        name: "example-mcp",
        authorization_token: "YOUR_TOKEN"
      }
    ],
    tools: [
      {
        type: "mcp_toolset",
        mcp_server_name: "example-mcp"
      }
    ],
    betas: ["mcp-client-2026-11-21"]
  });

  console.log(JSON.stringify(response, null, 2));
  ```

  ```csharp C#
  using Anthropic.Models.Beta;
  using Anthropic.Models.Beta.Messages;
  using Messages = Anthropic.Models.Messages;

  AnthropicClient client = new();

  var response = await client.Beta.Messages.Create(new MessageCreateParams
  {
      Model = Messages::Model.ClaudeOpus5_6,
      MaxTokens = 4096,
      Messages = [new BetaUserMessageParam { Content = "Chart our revenue by quarter." }],
      McpServers =
      [
          new()
          {
              Url = "https://example-server.modelcontextprotocol.io/sse",
              Name = "example-mcp",
              AuthorizationToken = "YOUR_TOKEN",
          },
      ],
      Tools = [new BetaMcpToolset("example-mcp")],
      Betas = [AnthropicBeta.McpClient2026_11_21],
  });

  Console.WriteLine(response);
  ```

  ```go Go
  client := anthropic.NewClient()

  response, err := client.Beta.Messages.New(context.TODO(), anthropic.BetaMessageNewParams{
  	Model:     anthropic.ModelClaudeOpus5_6,
  	MaxTokens: 4096,
  	Messages: []anthropic.BetaMessageParam{
  		anthropic.NewBetaUserMessage(anthropic.NewBetaTextBlock("Chart our revenue by quarter.")),
  	},
  	MCPServers: []anthropic.BetaRequestMCPServerURLDefinitionParam{
  		{
  			URL:                "https://example-server.modelcontextprotocol.io/sse",
  			Name:               "example-mcp",
  			AuthorizationToken: anthropic.String("YOUR_TOKEN"),
  		},
  	},
  	Tools: []anthropic.BetaToolUnionParam{
  		{OfMCPToolset: &anthropic.BetaMCPToolsetParam{
  			MCPServerName: "example-mcp",
  		}},
  	},
  	Betas: []anthropic.AnthropicBeta{anthropic.AnthropicBetaMCPClient2026_11_21},
  })
  if err != nil {
  	log.Fatal(err)
  }
  fmt.Println(response.RawJSON())
  ```

  ```java Java
  import com.anthropic.models.beta.AnthropicBeta;
  import com.anthropic.models.beta.messages.BetaMcpToolset;
  // ...
  import com.anthropic.models.beta.messages.BetaRequestMcpServerUrlDefinition;
  // ...

  void main() {
      AnthropicClient client = AnthropicOkHttpClient.fromEnv();

      MessageCreateParams params = MessageCreateParams.builder()
          .model(Model.CLAUDE_OPUS_5_6)
          .maxTokens(4096)
          .addUserMessage("Chart our revenue by quarter.")
          .addMcpServer(BetaRequestMcpServerUrlDefinition.builder()
              .url("https://example-server.modelcontextprotocol.io/sse")
              .name("example-mcp")
              .authorizationToken("YOUR_TOKEN")
              .build())
          .addTool(BetaMcpToolset.builder()
              .mcpServerName("example-mcp")
              .build())
          .addBeta(AnthropicBeta.MCP_CLIENT_2026_11_21)
          .build();

      BetaMessage response = client.beta().messages().create(params);
      IO.println(response);
  }
  ```

  ```php PHP
  use Anthropic\Beta\AnthropicBeta;
  // ...

  $client = new Client();

  $response = $client->beta->messages->create(
      maxTokens: 4096,
      messages: [
          ['role' => 'user', 'content' => 'Chart our revenue by quarter.']
      ],
      model: Model::CLAUDE_OPUS_5_6,
      mcpServers: [
          [
              'type' => 'url',
              'url' => 'https://example-server.modelcontextprotocol.io/sse',
              'name' => 'example-mcp',
              'authorization_token' => 'YOUR_TOKEN',
          ],
      ],
      tools: [
          [
              'type' => 'mcp_toolset',
              'mcp_server_name' => 'example-mcp',
          ],
      ],
      betas: [AnthropicBeta::MCP_CLIENT_2026_11_21],
  );

  echo $response;
  ```

  ```ruby Ruby
  client = Anthropic::Client.new

  response = client.beta.messages.create(
    model: Anthropic::Model::CLAUDE_OPUS_5_6,
    max_tokens: 4096,
    messages: [
      { role: "user", content: "Chart our revenue by quarter." }
    ],
    mcp_servers: [
      {
        type: "url",
        url: "https://example-server.modelcontextprotocol.io/sse",
        name: "example-mcp",
        authorization_token: "YOUR_TOKEN"
      }
    ],
    tools: [
      {
        type: "mcp_toolset",
        mcp_server_name: "example-mcp"
      }
    ],
    betas: [Anthropic::AnthropicBeta::MCP_CLIENT_2026_11_21]
  )

  puts response
  ```

  ```rust Rust
  use anthropic::{
      Client,
      types::{
          beta::{
              AnthropicBeta,
              messages::{
                  BetaMcpToolset, BetaMessageParam, BetaRequestMcpServerUrlDefinition,
                  MessageCreateParams,
              },
          },
          messages::Model,
      },
  };

  #[tokio::main]
  async fn main() -> anthropic::Result<()> {
      let client = Client::from_env()?;

      let server = BetaRequestMcpServerUrlDefinition::builder()
          .name("example-mcp")
          .url("https://example-server.modelcontextprotocol.io/sse")
          .authorization_token("YOUR_TOKEN")
          .build();
      let question = BetaMessageParam::user("Chart our revenue by quarter.");
      let params = MessageCreateParams::builder()
          .model(Model::ClaudeOpus5_6)
          .max_tokens(4096)
          .messages([question])
          .add_mcp_server(server)
          .add_tool(BetaMcpToolset::new("example-mcp"))
          .add_beta(AnthropicBeta::McpClient2026_11_21)
          .build();
      let response = client.beta().messages().create(params).await?;
      println!("{response:#?}");
      Ok(())
  }
  ```
</CodeGroup>

The response can start with [`mcp_tool_listing` blocks](https://platform.claude.com/docs/en/agents-and-tools/mcp-connector#pin-mcp-tool-list), so find the `mcp_tool_result` block by its `type`. Each image in its `content` is a base64 `image` block:

```json
{
  "type": "mcp_tool_result",
  "tool_use_id": "mcptoolu_014Q35RayjACSWkSj4X2yov1",
  "is_error": false,
  "content": [
    {
      "type": "text",
      "text": "Revenue by quarter"
    },
    {
      "type": "image",
      "source": {
        "type": "base64",
        "media_type": "image/png",
        "data": "iVBORw0KGgoAAAANSUhEUgAA..."
      }
    }
  ]
}
```

### Continue a conversation that has images

Send the assistant message back unchanged and keep sending `mcp-client-2026-11-21`. With any other `mcp-client` header, a request that has an image in an `mcp_tool_result` block returns a 400 error.

Images you send back count toward the request’s [image limits](https://platform.claude.com/docs/en/build-with-claude/vision#image-limits-and-costs).

### Handle images that the API leaves out

When the API leaves an image out, you and Claude get a `text` block in its place, and the response continues. The block says that an image was left out, but its wording can change. Check each block’s `type` before you read it as an image.

The API always leaves images out in these cases:

* The request doesn’t send `mcp-client-2026-11-21`.
* The tool reports an error.
* You use Claude Mythos Preview or a Claude 4.7 or earlier model.
* You use a Microsoft Foundry deployment [hosted on Azure](https://platform.claude.com/docs/en/build-with-claude/claude-in-microsoft-foundry#hosting-options).

It can also leave them out in cases such as these:

* The image is animated, very small, or in a format other than JPEG, PNG, GIF, or WebP.
* The images are too large, or there are too many.
* The tool returns the image after a [fallback model](https://platform.claude.com/docs/en/build-with-claude/refusals-and-fallback/server-side-fallback) takes over.
* The request turns on [tool result clearing](https://platform.claude.com/docs/en/build-with-claude/context-editing#tool-result-clearing).
* The request includes a tool or MCP server that the API recognizes as a health or finance service.
* Your organization or workspace uses [customer-managed encryption keys](https://platform.claude.com/docs/en/manage-claude/cmek), [Access Transparency](https://platform.claude.com/docs/en/manage-claude/access-transparency), or [zero data retention](https://platform.claude.com/docs/en/manage-claude/api-and-data-retention).

## Multiple MCP servers

You can connect to multiple MCP servers by including multiple server definitions in `mcp_servers` and a corresponding MCPToolset for each in the `tools` array:

```json
{
  "model": "claude-opus-5-6",
  "max_tokens": 1000,
  "messages": [
    {
      "role": "user",
      "content": "Use tools from both mcp-server-1 and mcp-server-2 to complete this task"
    }
  ],
  "mcp_servers": [
    {
      "type": "url",
      "url": "https://mcp.example1.com/sse",
      "name": "mcp-server-1",
      "authorization_token": "TOKEN1"
    },
    {
      "type": "url",
      "url": "https://mcp.example2.com/sse",
      "name": "mcp-server-2",
      "authorization_token": "TOKEN2"
    }
  ],
  "tools": [
    {
      "type": "mcp_toolset",
      "mcp_server_name": "mcp-server-1"
    },
    {
      "type": "mcp_toolset",
      "mcp_server_name": "mcp-server-2",
      "default_config": {
        "defer_loading": true
      }
    }
  ]
}
```

With many tools available, Claude selects based on tool names and descriptions. Clear, specific tool descriptions improve selection accuracy. For large tool sets (dozens of tools across several servers), consider enabling [`defer_loading`](https://platform.claude.com/docs/en/agents-and-tools/mcp-connector#tool-configuration-options) with the [Tool search tool](https://platform.claude.com/docs/en/agents-and-tools/tool-use/tool-search-tool) so only relevant tools are surfaced for each query.

## Authentication

For MCP servers that require OAuth authentication, you need an access token. The MCP connector beta supports passing an `authorization_token` parameter in the MCP server definition. Complete the OAuth flow to get the token before you call the API. Refresh the token as needed.

### Obtaining an access token for testing

The MCP inspector can guide you through the process of obtaining an access token for testing purposes.

1. Run the inspector with the following command. You need Node.js installed on your machine.

   ```bash
   npx @modelcontextprotocol/inspector
   ```

2. In the sidebar on the left, for **Transport type**, select either **SSE** or **Streamable HTTP**.

3. Enter the URL of the MCP server.

4. In the right area, click **Open Auth Settings** after **Need to configure authentication?**.

5. Click **Quick OAuth Flow** and authorize on the OAuth screen.

6. Follow the steps in the **OAuth Flow Progress** section of the inspector and click **Continue** until you reach **Authentication complete**.

7. Copy the `access_token` value.

8. Paste it into the `authorization_token` field in your MCP server configuration.

### Using the access token

Once you’ve obtained an access token, you can use it in your MCP server configuration:

```json
{
  "mcp_servers": [
    {
      "type": "url",
      "url": "https://example-server.modelcontextprotocol.io/sse",
      "name": "authenticated-server",
      "authorization_token": "YOUR_ACCESS_TOKEN_HERE"
    }
  ]
}
```

For detailed explanations of the OAuth flow, refer to the [Authorization section](https://modelcontextprotocol.io/specification/2025-11-25/basic/authorization) in the MCP specification.

## Client-side MCP helpers

If you manage your own MCP client connection (for example, with local stdio servers, MCP prompts, or MCP resources), the SDK provides helper functions that convert between MCP types and Claude API types. This eliminates manual conversion code when using an MCP SDK for your language (for example, the [TypeScript MCP SDK](https://github.com/modelcontextprotocol/typescript-sdk)) alongside the Anthropic SDK.

<Note>
  Use the [`mcp_servers` API parameter](https://platform.claude.com/docs/en/agents-and-tools/mcp-connector#using-the-mcp-connector-in-the-messages-api) when you have remote servers accessible by URL and only need tool support. Use the client-side helpers when you need local servers, prompts, resources, or more control over the connection with the base SDK.
</Note>

### Installation

Install both the Anthropic SDK and the MCP SDK:

<Tabs>
  <Tab title="Python">
    The MCP helpers are included in the `mcp` extra, which requires Python 3.10 or later:

    ```bash
    pip install "anthropic[mcp]"
    ```
  </Tab>

  <Tab title="TypeScript">
    ```bash
    npm install @anthropic-ai/sdk @modelcontextprotocol/sdk
    ```
  </Tab>

  <Tab title="C#">
    The helpers live in the separate `Anthropic.Mcp` package; the MCP client itself comes from the official [ModelContextProtocol package](https://www.nuget.org/packages/ModelContextProtocol):

    ```bash
    dotnet add package Anthropic.Mcp
    dotnet add package ModelContextProtocol
    ```
  </Tab>

  <Tab title="Go">
    The helpers live in the `mcp` subpackage of the Go SDK, which builds on the [MCP Go SDK](https://github.com/modelcontextprotocol/go-sdk):

    ```bash
    go get github.com/anthropics/anthropic-sdk-go/v2/mcp
    ```
  </Tab>

  <Tab title="Java">
    The helpers live in the separate `anthropic-java-mcp` artifact, which requires Java 17 or later (the base SDK supports Java 8). Add it alongside the base `anthropic-java` dependency:

    <Tabs>
      <Tab title="Gradle">
        ```kotlin
        implementation("com.anthropic:anthropic-java:3.27.0")
        implementation("com.anthropic:anthropic-java-mcp:3.27.0")
        ```
      </Tab>

      <Tab title="Maven">
        ```xml
        <dependency>
            <groupId>com.anthropic</groupId>
            <artifactId>anthropic-java</artifactId>
            <version>3.27.0</version>
        </dependency>
        <dependency>
            <groupId>com.anthropic</groupId>
            <artifactId>anthropic-java-mcp</artifactId>
            <version>3.27.0</version>
        </dependency>
        ```
      </Tab>
    </Tabs>
  </Tab>

  <Tab title="PHP">
    The helpers use the official [MCP PHP SDK](https://packagist.org/packages/mcp/sdk):

    ```bash
    composer require "anthropic-ai/sdk" "guzzlehttp/guzzle:^7" "mcp/sdk"
    ```
  </Tab>

  <Tab title="Ruby">
    The helpers use the official [`mcp` gem](https://rubygems.org/gems/mcp):

    ```bash
    bundle add anthropic mcp
    ```
  </Tab>

  <Tab title="Rust">
    The Rust SDK doesn’t have client-side MCP helpers. To use a remote server’s tools, set the [`mcp_servers` API parameter](https://platform.claude.com/docs/en/agents-and-tools/mcp-connector#using-the-mcp-connector-in-the-messages-api).
  </Tab>
</Tabs>

### Available helpers

Import the helpers for your language:

<CodeGroup exclude="shell">
  ```python Python
  from anthropic.lib.tools.mcp import (
      async_mcp_tool,
      mcp_message,
      mcp_resource_to_content,
      mcp_resource_to_file,
  )
  ```

  ```typescript TypeScript
  import {
    mcpTools,
    mcpMessages,
    mcpResourceToContent,
    mcpResourceToFile
  } from "@anthropic-ai/sdk/helpers/beta/mcp";
  ```

  ```csharp C#
  using Anthropic.Helpers.Beta;
  using Anthropic.Helpers.Beta.Mcp;
  ```

  ```go Go
  import (
  	"github.com/anthropics/anthropic-sdk-go/v2/mcp"
  )
  ```

  ```java Java
  import com.anthropic.helpers.McpBetaTool;
  import com.anthropic.mcp.BetaMcp;
  ```

  ```php PHP
  use Anthropic\Lib\Tools\BetaMcp;
  ```

  ```ruby Ruby
  require "anthropic"

  # The helpers are exposed on the Anthropic::Mcp module
  ```

  <CodeGroupItem language="Rust">
    The Rust SDK doesn’t have client-side MCP helpers.
  </CodeGroupItem>
</CodeGroup>

| Helper | Description |
| ----- | ----- |
| `async_mcp_tool(tool, mcp_client)` (typescript: `mcpTools(tools, mcpClient)`; csharp: `BetaMcp.ListToolsAsync(mcpClient)`; go: `mcp.NewBetaTools(tools, session)`; java: `BetaMcp.mcpTools(tools, mcpClient)`; php: `BetaMcp::tools($tools, $mcp)`; ruby: `Anthropic::Mcp.tools(tools, mcp_client)`) | Converts MCP tools to Claude API tools for use with `client.beta.messages.tool_runner()` (typescript: `client.beta.messages.toolRunner()`; java: `client.beta().messages().toolRunner()`; php: `$client->beta->messages->toolRunner()`; csharp: `client.Beta.Messages.ToolRunner()`; go: `client.Beta.Messages.NewToolRunner()`) |
| `mcp_message(message)` (typescript: `mcpMessages(messages)`; csharp: `BetaMcp.Messages(messages)`; go: `mcp.ToMessage(message)`; java: `BetaMcp.mcpMessages(messages)`; php: `BetaMcp::message($message)`; ruby: `Anthropic::Mcp.message(message)`) | Converts MCP prompt messages to Claude API message format |
| `mcp_resource_to_content(resource)` (typescript: `mcpResourceToContent(resource)`; csharp: `BetaMcp.ResourceToContent(resource)`; go: `mcp.ResourceToBlock(resource)`; java: `BetaMcp.mcpResourceContents(resource)`; php: `BetaMcp::resourceToContent($resource)`; ruby: `Anthropic::Mcp.resource_to_contents(resource)`) | Converts an MCP resource to a Claude API content block |
| `mcp_resource_to_file(resource)` (typescript: `mcpResourceToFile(resource)`; csharp: `BetaMcp.ResourceToFile(resource)`; go: `mcp.ResourceToFile(resource)`; java: `BetaMcp.mcpResourceFiles(resource)`; php: `BetaMcp::resourceToFile($resource)`; ruby: `Anthropic::Mcp.resource_to_files(resource)`) | Converts an MCP resource to a file object for upload |

### Use MCP tools

Convert MCP tools for use with the SDK’s [tool runner](https://platform.claude.com/docs/en/agents-and-tools/tool-use/tool-runner), which handles tool execution automatically:

<CodeGroup exclude="shell">
  ```python Python
  from anthropic.lib.tools.mcp import async_mcp_tool
  from mcp import ClientSession
  from mcp.client.stdio import StdioServerParameters, stdio_client

  client = AsyncAnthropic()


  async def main() -> None:
      # Connect to an MCP server
      server_params = StdioServerParameters(command="mcp-server")
      async with stdio_client(server_params) as (read, write):
          async with ClientSession(read, write) as mcp_client:
              await mcp_client.initialize()

              # List tools and convert them for the Claude API
              tools_result = await mcp_client.list_tools()
              runner = client.beta.messages.tool_runner(
                  model="claude-opus-5-6",
                  max_tokens=1024,
                  messages=[
                      {"role": "user", "content": "What tools do you have available?"},
                  ],
                  tools=[async_mcp_tool(tool, mcp_client) for tool in tools_result.tools],
              )

              final_message = await runner.until_done()
              print(final_message)


  asyncio.run(main())
  ```

  ```typescript TypeScript
  import {
    mcpTools,
    type MCPCallToolResultLike,
    type MCPClientLike
  } from "@anthropic-ai/sdk/helpers/beta/mcp";
  import { Client } from "@modelcontextprotocol/sdk/client/index.js";
  import { StdioClientTransport } from "@modelcontextprotocol/sdk/client/stdio.js";

  const anthropic = new Anthropic();

  // Connect to an MCP server
  const transport = new StdioClientTransport({ command: "mcp-server", args: [] });
  const mcpClient = new Client({ name: "my-client", version: "1.0.0" });
  await mcpClient.connect(transport);

  // List tools and convert them for the Claude API
  const { tools } = await mcpClient.listTools();

  // The MCP SDK's callTool return type still includes a legacy result shape that
  // mcpTools does not accept; narrow it. Drop this once MCPClientLike widens.
  const mcpClientForTools: MCPClientLike = {
    callTool: (params) => mcpClient.callTool(params) as Promise<MCPCallToolResultLike>
  };

  const finalMessage = await anthropic.beta.messages.toolRunner({
    model: "claude-opus-5-6",
    max_tokens: 1024,
    messages: [{ role: "user", content: "What tools do you have available?" }],
    tools: mcpTools(tools, mcpClientForTools)
  });

  console.log(finalMessage);
  ```

  ```csharp C#
  using Anthropic.Helpers.Beta;
  using Anthropic.Helpers.Beta.Mcp;
  using Anthropic.Models.Beta.Messages;
  using ModelContextProtocol.Client;
  using Messages = Anthropic.Models.Messages;

  var anthropic = new AnthropicClient();

  // Connect to an MCP server
  await using var mcpClient = await McpClient.CreateAsync(
      new StdioClientTransport(new StdioClientTransportOptions { Command = "mcp-server" })
  );

  // List tools and convert them for the Claude API
  var tools = await BetaMcp.ListToolsAsync(mcpClient);
  var runner = anthropic.Beta.Messages.ToolRunner(
      new MessageCreateParams
      {
          Model = Messages::Model.ClaudeOpus5_6,
          MaxTokens = 1024,
          Messages = [new BetaUserMessageParam { Content = "What tools do you have available?" }],
      },
      tools
  );

  var finalMessage = await runner.RunUntilDoneAsync();
  Console.WriteLine(finalMessage);
  ```

  ```go Go
  import (
  	// ...

  	// ...
  	"github.com/anthropics/anthropic-sdk-go/v2/mcp"
  	mcpsdk "github.com/modelcontextprotocol/go-sdk/mcp"
  )

  func main() {
  	client := anthropic.NewClient()
  	ctx := context.Background()

  	// Connect to an MCP server
  	mcpClient := mcpsdk.NewClient(&mcpsdk.Implementation{Name: "my-client", Version: "1.0.0"}, nil)
  	session, err := mcpClient.Connect(ctx, &mcpsdk.CommandTransport{Command: exec.Command("mcp-server")}, nil)
  	if err != nil {
  		log.Fatal(err)
  	}
  	defer session.Close()

  	// List tools and convert them for the Claude API
  	toolsResult, err := session.ListTools(ctx, nil)
  	if err != nil {
  		log.Fatal(err)
  	}
  	betaTools, err := mcp.NewBetaTools(toolsResult.Tools, session)
  	if err != nil {
  		log.Fatal(err)
  	}

  	runner := client.Beta.Messages.NewToolRunner(betaTools, anthropic.BetaToolRunnerParams{
  		BetaMessageNewParams: anthropic.BetaMessageNewParams{
  			Model:     anthropic.ModelClaudeOpus5_6,
  			MaxTokens: 1024,
  			Messages: []anthropic.BetaMessageParam{
  				anthropic.NewBetaUserMessage(anthropic.NewBetaTextBlock("What tools do you have available?")),
  			},
  		},
  	})

  	finalMessage, err := runner.RunToCompletion(ctx)
  	if err != nil {
  		log.Fatal(err)
  	}
  	fmt.Println(finalMessage.RawJSON())
  }
  ```

  ```java Java
  import com.anthropic.helpers.BetaToolRunner;
  import com.anthropic.helpers.McpBetaTool;
  import com.anthropic.mcp.BetaMcp;
  import com.anthropic.models.beta.messages.BetaMessage;
  import com.anthropic.models.beta.messages.MessageCreateParams;
  import com.anthropic.models.messages.Model;
  import io.modelcontextprotocol.client.McpClient;
  import io.modelcontextprotocol.client.McpSyncClient;
  import io.modelcontextprotocol.client.transport.ServerParameters;
  import io.modelcontextprotocol.client.transport.StdioClientTransport;
  import io.modelcontextprotocol.json.McpJsonDefaults;
  import io.modelcontextprotocol.spec.McpSchema;
  // ...

  void main() throws Exception {
      AnthropicClient anthropic = AnthropicOkHttpClient.fromEnv();

      // Connect to an MCP server
      StdioClientTransport transport = new StdioClientTransport(
          ServerParameters.builder("mcp-server").build(), McpJsonDefaults.getMapper());

      try (McpSyncClient mcpClient = McpClient.sync(transport)
              .clientInfo(new McpSchema.Implementation("my-client", "1.0.0"))
              .build()) {

          mcpClient.initialize();

          // List tools and convert them for the Claude API
          List<McpBetaTool> betaTools = BetaMcp.mcpTools(mcpClient.listTools().tools(), mcpClient);

          MessageCreateParams params = MessageCreateParams.builder()
              .model(Model.CLAUDE_OPUS_5_6)
              .maxTokens(1024L)
              .addUserMessage("What tools do you have available?")
              .addTools(betaTools)
              .build();

          // The runner yields one message for each assistant turn; the last is the final response
          BetaToolRunner runner = anthropic.beta().messages().toolRunner(params);
          BetaMessage finalMessage = null;
          for (BetaMessage message : runner) {
              finalMessage = message;
          }
          IO.println(finalMessage);
      }
  }
  ```

  ```php PHP
  use Anthropic\Lib\Tools\BetaMcp;
  use Mcp\Client;
  use Mcp\Client\Transport\HttpTransport;

  $anthropic = new Anthropic();

  // Connect to an MCP server. The PHP MCP client connects over HTTP; point this
  // at your server's endpoint.
  $mcp = Client::builder()->build();
  $mcp->connect(new HttpTransport('http://localhost:8000/mcp'));

  // List tools and convert them for the Claude API
  $runner = $anthropic->beta->messages->toolRunner(
      maxTokens: 1024,
      messages: [['role' => 'user', 'content' => 'What tools do you have available?']],
      model: 'claude-opus-5-6',
      tools: BetaMcp::tools($mcp->listTools()->tools, $mcp),
  );

  echo $runner->runUntilDone(), "\n";
  ```

  ```ruby Ruby
  require "mcp"

  anthropic = Anthropic::Client.new

  # Connect to an MCP server
  transport = MCP::Client::Stdio.new(command: "mcp-server")
  mcp_client = MCP::Client.new(transport: transport)
  mcp_client.connect

  # List tools and convert them for the Claude API
  runner = anthropic.beta.messages.tool_runner(
    model: "claude-opus-5-6",
    max_tokens: 1024,
    messages: [{ role: "user", content: "What tools do you have available?" }],
    tools: Anthropic::Mcp.tools(mcp_client.tools, mcp_client)
  )

  final_message = runner.run_until_finished.last
  puts final_message
  ```

  <CodeGroupItem language="Rust">
    The Rust SDK doesn’t have client-side MCP helpers. To use a remote server’s tools, set the [`mcp_servers` API parameter](https://platform.claude.com/docs/en/agents-and-tools/mcp-connector#using-the-mcp-connector-in-the-messages-api).
  </CodeGroupItem>
</CodeGroup>

### Use MCP prompts

Convert MCP prompt messages into Claude API message format:

<CodeGroup exclude="shell">
  ```python Python
  from anthropic.lib.tools.mcp import mcp_message

  prompt = await mcp_client.get_prompt(name="my-prompt")
  response = await client.beta.messages.create(
      model="claude-opus-5-6",
      max_tokens=1024,
      messages=[mcp_message(message) for message in prompt.messages],
  )

  print(response)
  ```

  ```typescript TypeScript
  import { mcpMessages } from "@anthropic-ai/sdk/helpers/beta/mcp";

  const { messages } = await mcpClient.getPrompt({ name: "my-prompt" });
  const response = await anthropic.beta.messages.create({
    model: "claude-opus-5-6",
    max_tokens: 1024,
    messages: mcpMessages(messages)
  });

  console.log(response);
  ```

  ```csharp C#
  var prompt = await mcpClient.GetPromptAsync("my-prompt");
  var response = await anthropic.Beta.Messages.Create(
      new MessageCreateParams
      {
          Model = Messages::Model.ClaudeOpus5_6,
          MaxTokens = 1024,
          Messages = BetaMcp.Messages(prompt.Messages),
      }
  );

  Console.WriteLine(response);
  ```

  ```go Go
  prompt, err := session.GetPrompt(ctx, &mcpsdk.GetPromptParams{Name: "my-prompt"})
  if err != nil {
  	log.Fatal(err)
  }

  messages := make([]anthropic.BetaMessageParam, 0, len(prompt.Messages))
  for _, promptMessage := range prompt.Messages {
  	message, err := mcp.ToMessage(promptMessage)
  	if err != nil {
  		log.Fatal(err)
  	}
  	messages = append(messages, message)
  }

  response, err := client.Beta.Messages.New(ctx, anthropic.BetaMessageNewParams{
  	Model:     anthropic.ModelClaudeOpus5_6,
  	MaxTokens: 1024,
  	Messages:  messages,
  })
  if err != nil {
  	log.Fatal(err)
  }
  fmt.Println(response.RawJSON())
  ```

  ```java Java
  McpSchema.GetPromptResult prompt = mcpClient.getPrompt(
      new McpSchema.GetPromptRequest("my-prompt", Map.of()));

  BetaMessage response = anthropic.beta().messages().create(MessageCreateParams.builder()
      .model(Model.CLAUDE_OPUS_5_6)
      .maxTokens(1024L)
      .messages(BetaMcp.mcpMessages(prompt.messages()))
      .build());

  IO.println(response);
  ```

  ```php PHP
  $prompt = $mcp->getPrompt('my-prompt');

  $response = $anthropic->beta->messages->create(
      maxTokens: 1024,
      messages: array_map(BetaMcp::message(...), $prompt->messages),
      model: 'claude-opus-5-6',
  );

  echo $response, "\n";
  ```

  ```ruby Ruby
  prompt = mcp_client.get_prompt(name: "my-prompt")

  response = anthropic.beta.messages.create(
    model: "claude-opus-5-6",
    max_tokens: 1024,
    messages: prompt["messages"].map { |message| Anthropic::Mcp.message(message) }
  )

  puts response
  ```

  <CodeGroupItem language="Rust">
    The Rust SDK doesn’t have client-side MCP helpers.
  </CodeGroupItem>
</CodeGroup>

### Use MCP resources

Convert MCP resources into content blocks to include in messages, or into file objects for upload:

<CodeGroup exclude="shell">
  ```python Python
  from anthropic.lib.tools.mcp import (
      mcp_resource_to_content,
      mcp_resource_to_file,
  )

  # As a content block in a message
  resource = await mcp_client.read_resource(uri="file:///path/to/doc.txt")
  response = await client.beta.messages.create(
      model="claude-opus-5-6",
      max_tokens=1024,
      messages=[
          {
              "role": "user",
              "content": [
                  mcp_resource_to_content(resource),
                  {"type": "text", "text": "Summarize this document"},
              ],
          }
      ],
  )
  print(response)

  # As a file upload
  file_resource = await mcp_client.read_resource(
      uri="file:///path/to/data.json",
  )
  uploaded = await client.files.upload(
      file=mcp_resource_to_file(file_resource),
  )
  print(uploaded.id)
  ```

  ```typescript TypeScript
  import { mcpResourceToContent, mcpResourceToFile } from "@anthropic-ai/sdk/helpers/beta/mcp";

  // As a content block in a message
  const resource = await mcpClient.readResource({ uri: "file:///path/to/doc.txt" });
  const response = await anthropic.beta.messages.create({
    model: "claude-opus-5-6",
    max_tokens: 1024,
    messages: [
      {
        role: "user",
        content: [
          mcpResourceToContent(resource),
          { type: "text", text: "Summarize this document" }
        ]
      }
    ]
  });
  console.log(response);

  // As a file upload
  const fileResource = await mcpClient.readResource({ uri: "file:///path/to/data.json" });
  const uploaded = await anthropic.files.upload({ file: mcpResourceToFile(fileResource) });
  console.log(uploaded.id);
  ```

  ```csharp C#
  // As a content block in a message
  var resource = await mcpClient.ReadResourceAsync("file:///path/to/doc.txt");
  var response = await anthropic.Beta.Messages.Create(
      new MessageCreateParams
      {
          Model = Messages::Model.ClaudeOpus5_6,
          MaxTokens = 1024,
          Messages =
          [
              new BetaUserMessageParam
              {
                  Content = new BetaMessageContentParam(
                      [
                          BetaMcp.ResourceToContent(resource),
                          new BetaTextBlockParam { Text = "Summarize this document" },
                      ]
                  ),
              },
          ],
      }
  );

  Console.WriteLine(response);

  // As a file upload
  var fileResource = await mcpClient.ReadResourceAsync("file:///path/to/data.json");
  var (filename, data, mediaType) = BetaMcp.ResourceToFile(fileResource);

  // Build the file part explicitly so the resource's file name and MIME type
  // carry through to the upload.
  var file = new BinaryContent { Stream = new MemoryStream(data), FileName = filename };
  if (mediaType is not null)
  {
      file.ContentType = new(mediaType);
  }

  var uploaded = await anthropic.Files.Upload(new FileUploadParams { File = file });
  Console.WriteLine(uploaded.ID);
  ```

  ```go Go
  // As a content block in a message
  resource, err := session.ReadResource(ctx, &mcpsdk.ReadResourceParams{URI: "file:///path/to/doc.txt"})
  if err != nil {
  	log.Fatal(err)
  }
  block, err := mcp.ResourceToBlock(resource)
  if err != nil {
  	log.Fatal(err)
  }

  response, err := client.Beta.Messages.New(ctx, anthropic.BetaMessageNewParams{
  	Model:     anthropic.ModelClaudeOpus5_6,
  	MaxTokens: 1024,
  	Messages: []anthropic.BetaMessageParam{
  		anthropic.NewBetaUserMessage(
  			// ResourceToBlock returns the tool-result content union; message
  			// content is a separate union type, so re-wrap the shared variants
  			// (mcp.ToMessage does the same internally).
  			anthropic.BetaContentBlockParamUnion{
  				OfText:     block.OfText,
  				OfImage:    block.OfImage,
  				OfDocument: block.OfDocument,
  			},
  			anthropic.NewBetaTextBlock("Summarize this document"),
  		),
  	},
  })
  if err != nil {
  	log.Fatal(err)
  }
  fmt.Println(response.RawJSON())

  // As a file upload
  fileResult, err := session.ReadResource(ctx, &mcpsdk.ReadResourceParams{URI: "file:///path/to/data.json"})
  if err != nil {
  	log.Fatal(err)
  }
  fileReader, err := mcp.ResourceToFile(fileResult)
  if err != nil {
  	log.Fatal(err)
  }
  uploaded, err := client.Files.Upload(ctx, anthropic.FileUploadParams{File: fileReader})
  if err != nil {
  	log.Fatal(err)
  }
  fmt.Println(uploaded.ID)
  ```

  ```java Java
  // As a content block in a message
  McpSchema.ReadResourceResult resource = mcpClient.readResource(
      new McpSchema.ReadResourceRequest("file:///path/to/doc.txt"));

  List<BetaContentBlockParam> content =
      new ArrayList<>(BetaMcp.mcpResourceContents(resource));
  content.add(BetaContentBlockParam.ofText(
      BetaTextBlockParam.builder()
          .text("Summarize this document")
          .build()));

  BetaMessage response = anthropic.beta().messages().create(MessageCreateParams.builder()
      .model(Model.CLAUDE_OPUS_5_6)
      .maxTokens(1024L)
      .addUserMessageOfContentBlockParams(content)
      .build());

  IO.println(response);

  // As a file upload
  McpSchema.ReadResourceResult fileResource = mcpClient.readResource(
      new McpSchema.ReadResourceRequest("file:///path/to/data.json"));

  McpResourceFile resourceFile = BetaMcp.mcpResourceFiles(fileResource).getFirst();

  // Build the file part explicitly so the resource's file name and MIME type
  // carry through to the upload.
  MultipartField.Builder<InputStream> fileField = MultipartField.<InputStream>builder()
      .value(new ByteArrayInputStream(resourceFile.content()))
      .filename(resourceFile.filename());
  resourceFile.mimeType().ifPresent(fileField::contentType);

  var uploaded = anthropic.files().upload(FileUploadParams.builder()
      .file(fileField.build())
      .build());

  IO.println(uploaded.id());
  ```

  ```php PHP
  // As a content block in a message
  $resource = $mcp->readResource('file:///path/to/doc.txt');

  $response = $anthropic->beta->messages->create(
      maxTokens: 1024,
      messages: [
          [
              'role' => 'user',
              'content' => [
                  BetaMcp::resourceToContent($resource),
                  ['type' => 'text', 'text' => 'Summarize this document'],
              ],
          ],
      ],
      model: 'claude-opus-5-6',
  );

  echo $response, "\n";

  // As a file upload
  $fileResource = $mcp->readResource('file:///path/to/data.json');
  $file = $anthropic->files->upload(file: BetaMcp::resourceToFile($fileResource));
  echo $file->id, "\n";
  ```

  ```ruby Ruby
  # As a content block in a message
  resource = mcp_client.read_resource(uri: "file:///path/to/doc.txt")

  response = anthropic.beta.messages.create(
    model: "claude-opus-5-6",
    max_tokens: 1024,
    messages: [
      {
        role: "user",
        content: [
          *Anthropic::Mcp.resource_to_contents(resource),
          { type: "text", text: "Summarize this document" }
        ]
      }
    ]
  )

  puts response

  # As a file upload
  file_resource = mcp_client.read_resource(uri: "file:///path/to/data.json")
  file = Anthropic::Mcp.resource_to_files(file_resource).first
  uploaded_file = anthropic.files.upload(file: file)
  puts uploaded_file.id
  ```

  <CodeGroupItem language="Rust">
    The Rust SDK doesn’t have client-side MCP helpers.
  </CodeGroupItem>
</CodeGroup>

### Error handling

The conversion functions fail with `UnsupportedMCPValueError` (go: `UnsupportedValueError`; java, csharp: `AnthropicInvalidDataException`) if an MCP value isn’t supported by the Claude API (thrown, or in Go returned as an error). This can occur with unsupported content types, MIME types, or resource links (resolve resource links with your MCP client before converting).

## Batch requests

You can include `mcp_servers` in [Message Batches API](https://platform.claude.com/docs/en/build-with-claude/batch-processing) requests. MCP tool calls through the Batches API are priced the same as those in regular Messages API requests.

## Turn off the MCP connector for your organization

An organization admin can turn off **Allow access to the MCP connector** on the [**Capabilities**](https://platform.claude.com/settings/capabilities) page of the Claude Console. The setting is on by default, and a change can take up to an hour to apply. With the setting off:

* A Messages API request that includes `mcp_servers` fails with the error code `organization_mcp_servers_disabled`.
* In a message batch, each request that includes `mcp_servers` gets an `errored` result.
* In Claude Managed Agents, [sessions can’t use MCP servers](https://platform.claude.com/docs/en/managed-agents/mcp-connector#when-your-organization-turns-off-the-mcp-connector).

The setting is available only on the Claude API, Claude Platform on AWS, and Claude Models on Google Cloud (Anthropic managed).

The setting doesn’t affect MCP clients that you run yourself. To keep using MCP tools, you can run your own client with the [client-side MCP helpers](https://platform.claude.com/docs/en/agents-and-tools/mcp-connector#client-side-mcp-helpers).

## Data retention

The MCP connector is not covered by ZDR arrangements. Data exchanged with MCP servers, including tool definitions and execution results, is retained according to Anthropic’s standard data retention policy.

## Migration guide

If you’re using the deprecated `mcp-client-2025-04-04` beta header, follow this guide to migrate to `mcp-client-2025-11-20`.

### Key changes

1. **New beta header:** Change from `mcp-client-2025-04-04` to `mcp-client-2025-11-20`.
2. **Tool configuration moved:** Tool configuration now lives in the `tools` array as MCPToolset objects, not in the MCP server definition.
3. **More flexible configuration:** The new pattern supports allowlisting, denylisting, and per-tool configuration.

### Migration steps

**Before (deprecated):**

```json
{
  "model": "claude-opus-5-6",
  "max_tokens": 1000,
  "messages": [
    // ...
  ],
  "mcp_servers": [
    {
      "type": "url",
      "url": "https://mcp.example.com/sse",
      "name": "example-mcp",
      "authorization_token": "YOUR_TOKEN",
      "tool_configuration": {
        "enabled": true,
        "allowed_tools": ["tool1", "tool2"]
      }
    }
  ]
}
```

**After (current):**

```json
{
  "model": "claude-opus-5-6",
  "max_tokens": 1000,
  "messages": [
    // ...
  ],
  "mcp_servers": [
    {
      "type": "url",
      "url": "https://mcp.example.com/sse",
      "name": "example-mcp",
      "authorization_token": "YOUR_TOKEN"
    }
  ],
  "tools": [
    {
      "type": "mcp_toolset",
      "mcp_server_name": "example-mcp",
      "default_config": {
        "enabled": false
      },
      "configs": {
        "tool1": {
          "enabled": true
        },
        "tool2": {
          "enabled": true
        }
      }
    }
  ]
}
```

### Common migration patterns

| Old pattern | New pattern |
| ----- | ----- |
| No `tool_configuration` (all tools enabled) | MCPToolset with no `default_config` or `configs` |
| `tool_configuration.enabled: false` | MCPToolset with `default_config.enabled: false` |
| `tool_configuration.allowed_tools: [...]` | MCPToolset with `default_config.enabled: false` and specific tools enabled in `configs` |

## Deprecated version: mcp-client-2025-04-04

<Warning>
  This version is deprecated. Migrate to `mcp-client-2025-11-20` using the preceding [migration guide](https://platform.claude.com/docs/en/agents-and-tools/mcp-connector#migration-guide).
</Warning>

The previous version of the MCP connector included tool configuration directly in the MCP server definition:

```json
{
  "mcp_servers": [
    {
      "type": "url",
      "url": "https://example-server.modelcontextprotocol.io/sse",
      "name": "example-mcp",
      "authorization_token": "YOUR_TOKEN",
      "tool_configuration": {
        "enabled": true,
        "allowed_tools": ["example_tool_1", "example_tool_2"]
      }
    }
  ]
}
```

### Deprecated field descriptions

| Property | Type | Description |
| ----- | ----- | ----- |
| `tool_configuration` | object | **Deprecated:** Use MCPToolset in the `tools` array instead |
| `tool_configuration.enabled` | boolean | **Deprecated:** Use `default_config.enabled` in MCPToolset |
| `tool_configuration.allowed_tools` | array | **Deprecated:** Use allowlist pattern with `configs` in MCPToolset |

## Availability

MCP connector is in beta on every model.

### API support

* **[Messages API](https://platform.claude.com/docs/en/build-with-claude/working-with-messages)**: Pass `mcp_servers` and a matching `mcp_toolset` in `tools` on each request. For OAuth servers you get and refresh the access token yourself and pass it as `authorization_token`.
* **[Managed Agents](https://platform.claude.com/docs/en/managed-agents/overview)**: Declare MCP servers on the agent. Each session supplies credentials by referencing a vault, so secrets stay out of the agent definition.

#### Claude API, [Claude Platform on AWS](https://platform.claude.com/docs/en/build-with-claude/claude-platform-on-aws), [Claude Models on Google Cloud (Anthropic managed)](https://platform.claude.com/docs/en/build-with-claude/claude-models-on-google-cloud/anthropic-managed)

| API | Status | Models |
| ----- | ----- | ----- |
| [Messages API](https://platform.claude.com/docs/en/build-with-claude/working-with-messages) | Beta | [All models](https://platform.claude.com/docs/en/models/overview) |
| [Managed Agents](https://platform.claude.com/docs/en/managed-agents/overview) | Beta | All models |

#### [Microsoft Foundry](https://platform.claude.com/docs/en/build-with-claude/claude-in-microsoft-foundry)

| API | Status | Models |
| ----- | ----- | ----- |
| [Messages API](https://platform.claude.com/docs/en/build-with-claude/working-with-messages) | Beta | All models |

### Required beta headers

[Beta headers overview](https://platform.claude.com/docs/en/api/beta-headers)

Beta headers allow you to access experimental features and new model capabilities before they become part of the standard API.

| Header | APIs | Cloud platforms |
| ----- | ----- | ----- |
| `mcp-client-2026-11-21` or `mcp-client-2026-09-15` or `mcp-client-2025-11-20` | [Messages API](https://platform.claude.com/docs/en/build-with-claude/working-with-messages) | Claude API, Claude Models on Google Cloud (Anthropic managed) |
| `mcp-client-2026-11-21` or `mcp-client-2025-11-20` | [Messages API](https://platform.claude.com/docs/en/build-with-claude/working-with-messages) | Claude Platform on AWS, Microsoft Foundry |

### Data handling

[Data handling overview](https://platform.claude.com/docs/en/manage-claude/api-and-data-retention#feature-eligibility)

| Item | Zero data retention | HIPAA |
| ----- | ----- | ----- |
| Status | Not eligible | Not eligible |
| Details | Data retained according to standard policy. [Learn more](https://platform.claude.com/docs/en/agents-and-tools/mcp-connector#data-retention) | — |

Applicable endpoints:

* `/v1/messages` with `mcp_servers`