---
title: Remote MCP servers
url: https://platform.claude.com/docs/en/agents-and-tools/remote-mcp-servers
description: Connect Claude to third-party remote MCP servers through the MCP connector API. Browse example servers and review the steps to connect.
---

Several companies have deployed remote MCP servers that developers can connect to by using the Anthropic MCP connector API. These servers expand the capabilities available to developers and end users by providing remote access to various services and tools through the MCP protocol.

<Note>
  The remote MCP servers listed later on this page are third-party services designed to work with the Claude API. These servers are not owned, operated, or endorsed by Anthropic. Users should only connect to remote MCP servers they trust and should review each server’s security practices and terms before connecting.
</Note>

## Connecting to remote MCP servers

To connect to a remote MCP server:

1. Review the documentation for the specific server you want to use.
2. Ensure you have the necessary authentication credentials.
3. Follow the server-specific connection instructions provided by each company.

For more information about using remote MCP servers with the Claude API, see [MCP connector](https://platform.claude.com/docs/en/agents-and-tools/mcp-connector).

<Note>
  Once connected, remote MCP tools follow the same triggering behavior as any other tool. See [When Claude uses MCP tools](https://platform.claude.com/docs/en/agents-and-tools/mcp-connector#when-claude-uses-mcp-tools).
</Note>

## Remote MCP server examples

<MCPServersTable />

<Note>
  **Looking for more?** [Find hundreds more MCP servers on GitHub](https://github.com/modelcontextprotocol/servers).
</Note>
